# Email

Examples of the email system a firm may use. This plugin ships a connector for each of them:

- Gmail
- Microsoft 365

Either one can be the firm's email. The list gives examples, not a preference.

The list says which systems exist, never which are connected. Whether one is connected in this session is settled only by looking for its tools, so never report a system as connected or not connected because it appears here.
